# Commit Commands Plugin

Streamline your git workflow with simple commands for committing, pushing, and creating pull requests.

## Overview

The Commit Commands Plugin automates common git operations, reducing context switching and manual command execution. Instead of running multiple git commands, use a single slash command to handle your entire workflow.

## Commands

### `/commit`

Creates a git commit with an automatically generated commit message based on staged and unstaged changes.

**What it does:**
1. Analyzes current git status
2. Reviews both staged and unstaged changes
3. Examines recent commit messages to match your repository's style
4. Drafts an appropriate commit message
5. Stages relevant files
6. Creates the commit

**Usage:**
```bash
/commit
```

**Example workflow:**
```bash
# Make some changes to your code
# Then simply run:
/commit

# Claude will:
# - Review your changes
# - Stage the files
# - Create a commit with an appropriate message
# - Show you the commit status
```

**Features:**
- Automatically drafts commit messages that match your repo's style
- Follows conventional commit practices
- Avoids committing files with secrets (.env, credentials.json)
- Includes Claude Code attribution in commit message

### `/commit-push-pr`

Complete workflow command that commits, pushes, and creates a pull request in one step.

**What it does:**
1. Creates a new branch (if currently on main)
2. Stages and commits changes with an appropriate message
3. Pushes the branch to origin
4. Creates a pull request using `gh pr create`
5. Provides the PR URL

**Usage:**
```bash
/commit-push-pr
```

**Example workflow:**
```bash
# Make your changes
# Then run:
/commit-push-pr

# Claude will:
# - Create a feature branch (if needed)
# - Commit your changes
# - Push to remote
# - Open a PR with summary and test plan
# - Give you the PR URL to review
```

**Features:**
- Analyzes all commits in the branch (not just the latest)
- Creates comprehensive PR descriptions with:
  - Summary of changes (1-3 bullet points)
  - Test plan checklist
  - Claude Code attribution
- Handles branch creation automatically
- Uses GitHub CLI (`gh`) for PR creation

**Requirements:**
- GitHub CLI (`gh`) must be installed and authenticated
- Repository must have a remote named `origin`

### `/clean_gone`

Cleans up local branches that have been deleted from the remote repository.

**What it does:**
1. Lists all local branches to identify [gone] status
2. Identifies and removes worktrees associated with [gone] branches
3. Deletes all branches marked as [gone]
4. Provides feedback on removed branches

**Usage:**
```bash
/clean_gone
```

**Example workflow:**
```bash
# After PRs are merged and remote branches are deleted
/clean_gone

# Claude will:
# - Find all branches marked as [gone]
# - Remove any associated worktrees
# - Delete the stale local branches
# - Report what was cleaned up
```

**Features:**
- Handles both regular branches and worktree branches
- Safely removes worktrees before deleting branches
- Shows clear feedback about what was removed
- Reports if no cleanup was needed

**When to use:**
- After merging and deleting remote branches
- When your local branch list is cluttered with stale branches
- During regular repository maintenance

## Installation

This plugin is included in the Claude Code repository. The commands are automatically available when using Claude Code.

## Best Practices

### Using `/commit`
- Review the staged changes before committing
- Let Claude analyze your changes and match your repo's commit style
- Trust the automated message, but verify it's accurate
- Use for routine commits during development

### Using `/commit-push-pr`
- Use when you're ready to create a PR
- Ensure all your changes are complete and tested
- Claude will analyze the full branch history for the PR description
- Review the PR description and edit if needed
- Use when you want to minimize context switching

### Using `/clean_gone`
- Run periodically to keep your branch list clean
- Especially useful after merging multiple PRs
- Safe to run - only removes branches already deleted remotely
- Helps maintain a tidy local repository

## Workflow Integration

### Quick commit workflow:
```bash
# Write code
/commit
# Continue development
```

### Feature branch workflow:
```bash
# Develop feature across multiple commits
/commit  # First commit
# More changes
/commit  # Second commit
# Ready to create PR
/commit-push-pr
```

### Maintenance workflow:
```bash
# After several PRs are merged
/clean_gone
# Clean workspace ready for next feature
```

## Requirements

- Git must be installed and configured
- For `/commit-push-pr`: GitHub CLI (`gh`) must be installed and authenticated
- Repository must be a git repository with a remote

## Troubleshooting

### `/commit` creates empty commit

**Issue**: No changes to commit

**Solution**:
- Ensure you have unstaged or staged changes
- Run `git status` to verify changes exist

### `/commit-push-pr` fails to create PR

**Issue**: `gh pr create` command fails

**Solution**:
- Install GitHub CLI: `brew install gh` (macOS) or see [GitHub CLI installation](https://cli.github.com/)
- Authenticate: `gh auth login`
- Ensure repository has a GitHub remote

### `/clean_gone` doesn't find branches

**Issue**: No branches marked as [gone]

**Solution**:
- Run `git fetch --prune` to update remote tracking
- Branches must be deleted from the remote to show as [gone]

## Tips

- **Combine with other tools**: Use `/commit` during development, then `/commit-push-pr` when ready
- **Let Claude draft messages**: The commit message analysis learns from your repo's style
- **Regular cleanup**: Run `/clean_gone` weekly to maintain a clean branch list
- **Review before pushing**: Always review the commit message and changes before pushing

## Author

Anthropic (support@anthropic.com)

## Version

1.0.1
