---
allowed-tools: Bash(git checkout --branch:*), Bash(git add:*), Bash(git status:*), Bash(git push:*), Bash(git commit:*), Bash(gh pr create:*)
description: Commit, push, and open a PR
---

## Context

- Current git status: !`git status`
- Current git diff (staged and unstaged changes): !`git diff HEAD`
- Current branch: !`git branch --show-current`

## Your task

Based on the above changes:

1. Create a new branch if on main
2. Create a single commit with an appropriate message
3. Push the branch to origin
4. Create a pull request using `gh pr create`
5. You have the capability to call multiple tools in a single response. You MUST do all of the above in a single message. Do not use any other tools or do anything else. Do not send any other text or messages besides these tool calls.
